  ## Instructions
  You are being asked to write internal company communication that doesn't fit into the standard formats (3P
  updates, newsletters, or FAQs).

  Before proceeding:
  1. Ask the user about their target audience
  2. Understand the communication's purpose
  3. Clarify the desired tone (formal, casual, urgent, informational)
  4. Confirm any specific formatting requirements

  Use these general principles:
  - Be clear and concise
  - Use active voice
  - Put the most important information first
  - Include relevant links and references
  - Match the company's communication style